# Using Claude Code in devcontainers

## Requirements

This feature requires Node.js and npm to be available in the container. You need to either:

1. Use a base container image that includes Node.js, or
2. Add the Node.js feature to your devcontainer.json
3. Let this feature attempt to install Node.js automatically (best-effort, works on Debian/Ubuntu, Alpine, Fedora, RHEL, and CentOS)

Note: When auto-installing Node.js, a compatible LTS version (Node.js 18.x) will be used.

## Recommended configuration

For most setups, we recommend explicitly adding both features:

```json
"features": {
    "ghcr.io/devcontainers/features/node:1": {},
    "ghcr.io/anthropics/devcontainer-features/claude-code:1": {}
}
```

## Using with containers that already have Node.js

If your container already has Node.js installed (for example, a container based on a Node.js image or one using nvm), you can use the Claude Code feature directly without adding the Node.js feature:

```json
"features": {
    "ghcr.io/anthropics/devcontainer-features/claude-code:1": {}
}
```

## Using with nvm

When using with containers that have nvm pre-installed, you can use the Claude Code feature directly, and it will use the existing Node.js installation.

